# Reading Schwab accounts

These rules are for a read of Schwab, a custodian. Such a read pulls a household's accounts, balances, positions, tax lots, gains, transactions, money movement or alerts. These rules say what is particular to Schwab's answers. Everything else about the read follows the read's own instructions. That includes the fields it fills and the status it returns.

**Find the household's accounts with `schwab-as-list-account-owners`.** Search it by each household member's name. It gives each person's `role` on the account, which tells an owner apart from someone who only has authority over the account. `schwab-as-list-accounts` takes a name too, but returns no role.

**Pass the account keys you were handed.** Schwab returns each account as a masked number, such as `****1234`, together with an `accountKey`. Every tool that takes an account takes the key. The masked number is not a valid input. A key is good for this conversation only. Never return one in a field.

**An account's date opened is its `establishedDate`.** `schwab-as-list-accounts` and `schwab-as-list-profiles` return it. `linkedToMasterDate` is the date the account was linked to the firm's master account, not the date it was opened. `schwab-as-list-account-owners` returns only `linkedToMasterDate`, so read the date opened from `schwab-as-list-accounts`.

**Only read, and leave the alert inbox as you found it.** Every Schwab tool reads. One of them also changes something. `schwab-as-list-alert-details` marks each alert it returns as viewed in the advisor's Schwab alert inbox, in the advisor's name. Never call it to fill a field. Call it only when the advisor asks what an alert says. Tell them first that reading it marks the alert as viewed. `schwab-as-list-alerts` gives each alert's subject, type, priority, status, reply type and date. That is all a read needs. An alert is open when its status is New or its reply type asks for action. The service-request status feed only reads. You may use it.

**Alert and status-feed dates are Eastern Time.** Leave out the end date. It defaults to now. An end date later than the present moment in Eastern Time is refused. Alerts go back at most 18 months. The status feed goes back at most 90 days.

**A transactions window takes both dates.** `schwab-as-list-transactions` refuses `filterStartDate` without `filterEndDate`, and the reverse. Supply both, or neither for its default window.

**Cost basis can be closed to the login.** The unrealized gain, tax lot, realized gain and cost-basis preference tools can return `401 Unauthorized` while every other tool answers. That happens when the advisor's login isn't entitled to cost-basis data. Treat it as the tool's error. Quote it. Mark the gain, lot, holding-period and cost-basis fields as not available. Never work out a gain, a cost or a holding period from transactions or positions instead.

**Return each account holder with the role Schwab gives.**

**Schwab reports no account beneficiaries.** Mark every beneficiary field "— not available (Schwab doesn't report account beneficiaries)". A name on a money-movement instruction is the payee of that instruction. It is never an account's beneficiary.

**Leave out IDs, and leave out contact details unless asked.** Never return a position, lot, transaction, alert or feed ID. Never return a taxpayer ID, even masked. Schwab returns email addresses, phone numbers and mailing addresses in full. They appear in account profiles, document preferences and the status feed. Leave them out of every field and document unless the advisor asked for them. When the advisor asks what contact details Schwab has on file for a client, give the ones Schwab returned. The counterparty on a money movement can include a bank account number. Return the counterparty's name, and mask any account number in it.

**Carry values in the form Schwab gives them, and say what that form means.**

- Amounts come back as numbers. The day change comes back as text, such as `+$8.84(0.77%)`. Carry it as given. An amount in parentheses with no sign is a loss or a negative amount. Carry it as given, and mark it as a loss.
- A holding period comes back as a number of days or as a label meaning long-term. A number of days means the lot is short-term. Carry it as given.
- The "percent of account" figure is a fraction from 0 to 1. It is a share of the account's long securities market value, not of the account's total value. `0.2479` means 24.79% of the securities held long. Carry it as given. Put the position's market value and the account's long securities market value beside it. Never convert it.

**A holding can come back in more than one row.** Schwab lists a security once for each way it is held. One row can be of type Cash and another of type Margin. Return them as one holding. Add the rows' quantities, market values and percentages together. Say in `notes` which holdings you combined.

**Balances carry their as-of time.** Read balances with `schwab-as-list-balances`, even for one account. It is the only balance tool that returns an as-of time. That time is Eastern Time. Carry it with every balance and position figure. Where a figure has no as-of time, say so. Never give today's date in its place.

**Report accounts Schwab rejects.** The tools that take several accounts list any account they couldn't read under `invalidAccounts`. Say in `notes` which accounts those were. Name them by masked number. Never fill their fields from another account.

**Follow a list to its end.** Some lists come back one page at a time. Read every page before you fill a field from the list. If a page couldn't be read, say so in `notes`.
